# Individual Contributor License Agreement ("Agreement") v2.2

Thank you for your interest in the Anthropic Terraform project (the "Project"), owned and managed by Anthropic, PBC (the "Company"). To clarify the intellectual property license granted with Contributions from any person or entity, the Company must have on file a signed Contributor License Agreement ("CLA") from each Contributor, indicating agreement with the license terms below. This agreement is for your protection as a Contributor as well as the protection of the Company and its users. It does not change your rights to use your own Contributions for any other purpose.

You accept and agree to the following terms and conditions for Your Contributions (present and future) that you submit to the Company. In return, the Company shall not use Your Contributions in a way that is contrary to the public benefit or inconsistent with its bylaws in effect at the time of the Contribution. Except for the license granted herein to the Company and recipients of software distributed by the Company, You reserve all right, title, and interest in and to Your Contributions.

## 1. Definitions

"You" (or "Your") shall mean the copyright owner or legal entity authorized by the copyright owner that is making this Agreement with the Company. For legal entities, the entity making a Contribution and all other entities that control, are controlled by, or are under common control with that entity are considered to be a single Contributor. For the purposes of this definition, "control" means (i) the power, direct or indirect, to cause the direction or management of such entity, whether by contract or otherwise, or (ii) ownership of fifty percent (50%) or more of the outstanding shares, or (iii) beneficial ownership of such entity.

"Contribution" shall mean any original work of authorship, including any modifications or additions to an existing work, that is intentionally submitted by You to the Company for inclusion in, or documentation of, any of the products owned or managed by the Company (the "Work"). For the purposes of this definition, "submitted" means any form of electronic, verbal, or written communication sent to the Company or its representatives, including but not limited to communication on electronic mailing lists, source code control systems, and issue tracking systems that are managed by, or on behalf of, the Company for the purpose of discussing and improving the Work, but excluding communication that is conspicuously marked or otherwise designated in writing by You as "Not a Contribution."

## 2. Grant of Copyright License

Subject to the terms and conditions of this Agreement, You hereby grant to the Company and to recipients of software distributed by the Company a perpetual, worldwide, non-exclusive, no-charge, royalty-free, irrevocable copyright license to reproduce, prepare derivative works of, publicly display, publicly perform, sublicense, and distribute Your Contributions and such derivative works.

## 3. Grant of Patent License

Subject to the terms and conditions of this Agreement, You hereby grant to the Company and to recipients of software distributed by the Company a perpetual, worldwide, non-exclusive, no-charge, royalty-free, irrevocable (except as stated in this section) patent license to make, have made, use, offer to sell, sell, import, and otherwise transfer the Work, where such license applies only to those patent claims licensable by You that are necessarily infringed by Your Contribution(s) alone or by combination of Your Contribution(s) with the Work to which such Contribution(s) was submitted. If any entity institutes patent litigation against You or any other entity (including a cross-claim or counterclaim in a lawsuit) alleging that your Contribution, or the Work to which you have contributed, constitutes direct or contributory patent infringement, then any patent licenses granted to that entity under this Agreement for that Contribution or Work shall terminate as of the date such litigation is filed.

## 4. Legal Entitlement

You represent that you are legally entitled to grant the above license. If your employer(s) has rights to intellectual property that you create that includes your Contributions, you represent that you have received permission to make Contributions on behalf of that employer, that your employer has waived such rights for your Contributions to the Company, or that your employer has executed a separate Corporate CLA with the Company.

## 5. Original Creation

You represent that each of Your Contributions is Your original creation (see section 7 for submissions on behalf of others). You represent that Your Contribution submissions include complete details of any third-party license or other restriction (including, but not limited to, related patents and trademarks) of which you are personally aware and which are associated with any part of Your Contributions.

## 6. Support and Warranties

You are not expected to provide support for Your Contributions, except to the extent You desire to provide support. You may provide support for free, for a fee, or not at all. Unless required by applicable law or agreed to in writing, You provide Your Contributions on an "AS IS" BASIS, WITHOUT WARRANTIES OR CONDITIONS OF ANY KIND, either express or implied, including, without limitation, any warranties or conditions of TITLE, NON-INFRINGEMENT, MERCHANTABILITY, or FITNESS FOR A PARTICULAR PURPOSE.

## 7. Third-Party Work

Should You wish to submit work that is not Your original creation, You may submit it to the Company separately from any Contribution, identifying the complete details of its source and of any license or other restriction (including, but not limited to, related patents, trademarks, and license agreements) of which you are personally aware, and conspicuously marking the work as "Submitted on behalf of a third-party: [named here]".

## 8. Notification

You agree to notify the Company of any facts or circumstances of which you become aware that would make these representations inaccurate in any respect.
