# Anthropic Terraform Provider

> [!NOTE]
> **Public beta.** This provider is beta pre-release software, provided under your agreement with Anthropic, such as the [Commercial Terms of Service](https://www.anthropic.com/legal/commercial-terms), and the Beta Services section of the [Service Specific Terms](https://www.anthropic.com/legal/service-specific-terms).
>
> As we continue development, there may be breaking changes that require updates to your configuration.
>
> **We'd love your feedback!** Please share any suggestions, bug reports, feature requests, or general thoughts by [filing an issue](https://github.com/anthropics/terraform-provider-anthropic/issues/new).

The Anthropic Terraform provider manages your Anthropic organization and your Claude Managed Agents resources as code.

## Documentation

Full documentation is available at **[platform.claude.com/docs/en/cli-sdks-libraries/sdks/terraform](https://platform.claude.com/docs/en/cli-sdks-libraries/sdks/terraform)**.
The [Terraform Registry](https://registry.terraform.io/providers/anthropics/anthropic/latest/docs) has a reference page for every resource and data source.

## Installation

`terraform init` installs the provider from the Terraform Registry for any configuration that uses `source = "anthropics/anthropic"`.

`anthropics/anthropic` is the only official source address for this provider.
A provider runs with access to your Anthropic credentials, and one installed from any other address could read them.

## Getting started

<!-- x-release-please-start-version -->

```hcl
terraform {
  required_providers {
    anthropic = {
      source  = "anthropics/anthropic"
      version = "~> 0.5.1"
    }
  }
}

provider "anthropic" {
  organization_id = "00000000-0000-0000-0000-000000000000" # From Organization settings in the Claude Console
}

resource "anthropic_workspace" "research" {
  name = "research"
}
```

<!-- x-release-please-end -->

Set up a credential, then run `terraform init` and `terraform apply`:

- In a pipeline, use a [workload identity federation profile](https://platform.claude.com/docs/en/cli-sdks-libraries/sdks/terraform/authentication#run-terraform-from-a-pipeline) with the [`org:admin` scope](https://platform.claude.com/docs/en/cli-sdks-libraries/sdks/terraform/authentication#organization-credentials).
- At a terminal, run `ant auth login --profile admin --scope org:admin` with the [`ant` CLI](https://platform.claude.com/docs/en/cli-sdks-libraries/cli/quickstart), then `export ANTHROPIC_PROFILE=admin`.
- If you can use neither, set `ANTHROPIC_API_KEY` to an Admin API key.

With a profile, unset `ANTHROPIC_API_KEY` and `ANTHROPIC_AUTH_TOKEN`, because the provider uses them first.
For other credentials, see [Authenticate the Terraform provider](https://platform.claude.com/docs/en/cli-sdks-libraries/sdks/terraform/authentication).

The [`examples`](examples) directory has complete configurations.

## Requirements

[Terraform](https://developer.hashicorp.com/terraform/install) 1.0 or later (1.11 or later to set write-only secrets).

## Contributing

This provider is maintained by Anthropic.
See [CONTRIBUTING.md](./CONTRIBUTING.md).

## License

This project is licensed under the Apache License, Version 2.0 (see [LICENSE](LICENSE)), except for files whose header names another license.
Files with HashiCorp's copyright header are licensed under the Mozilla Public License 2.0.
Files with the Go Authors' copyright notice contain code adapted from the Go standard library, which is under a BSD 3-Clause license.
